# SEC Compliance Checklist for Client-Facing Content
*Reference for the Claude for Financial Advisors compliance skill. Snapshot of the rules as of July 2026 — verify against current SEC guidance (sec.gov Marketing Rule FAQ, Division of Examinations Risk Alerts) for high-stakes reviews.*

## 1. Scope Determination

- [ ] Is the sender an SEC-registered RIA, state-registered adviser, dual registrant (RIA + BD), or broker-dealer only? That decides which rules govern. The Marketing Rule's checks are the advertisement test below and sections 2–4; section 5 applies to every firm type:
  - **SEC-registered RIA**: Rule 206(4)-1 (the Marketing Rule, which binds advisers registered or required to be registered with the SEC) and Section 206
  - **Dual registrant**: both, plus FINRA 2210 and Reg BI (section 8)
  - **State-registered adviser**: Section 206; the state's own advertising rule governs, so the Marketing Rule's checks run as a proxy and the CCO should check the state's rule
  - **Broker-dealer only**: FINRA 2210 and Reg BI (section 8); the Marketing Rule's checks and Section 206 are not applicable
- [ ] Is the communication an **advertisement** under Rule 206(4)-1?
  - Direct or indirect communication that **offers advisory services** to prospective clients or private fund investors, or **new or additional** advisory services to current clients or private fund investors, AND goes to **more than one person**, OR
  - The same, to **one or more persons**, if it includes hypothetical performance (unless in response to an unsolicited request for that hypothetical performance, or to a private fund investor in a one-on-one), OR
  - Any **compensated testimonial or endorsement** (cash or non-cash)
- [ ] Exclusions: extemporaneous live oral communications; information in regulatory filings; most one-to-one communications without hypothetical performance (a one-to-one communication with hypothetical performance is decided by the second test above)
- [ ] Even if NOT an advertisement: Section 206 antifraud duties (no untrue statements, no misleading omissions, disclose conflicts) apply to **all** of an adviser's client communications

## 2. Seven General Prohibitions — 206(4)-1(a)

Flag any content that:
1. [ ] Includes an untrue statement of a material fact, or omits a material fact necessary to make the statement not misleading
2. [ ] Includes a material statement of fact the adviser has no reasonable basis to believe it can **substantiate upon SEC demand**
3. [ ] Includes information that would reasonably be likely to cause an **untrue or misleading implication or inference** about a material fact
4. [ ] Discusses **potential benefits** without fair and balanced treatment of **material risks or limitations**
5. [ ] References **specific investment advice** in a manner that is not fair and balanced (cherry-picked winners)
6. [ ] Includes or excludes **performance results**, or presents time periods, in a manner that is not fair and balanced
7. [ ] Is **otherwise materially misleading**

## 3. Performance Advertising

- [ ] **Net performance** shown with at least equal prominence wherever gross is shown, same time period and methodology
- [ ] Performance of any portfolio or composite (other than a private fund) includes **1-, 5-, and 10-year** periods (or the portfolio's life if shorter), each with equal prominence and ending no earlier than the most recent calendar year-end
- [ ] No statement or implication that the SEC has **approved or reviewed** any performance calculation
- [ ] **Related performance**: includes all related portfolios (or meets the carve-out criteria)
- [ ] **Extracted performance**: provides (or offers to provide) results of the **total portfolio** it was extracted from
- [ ] **Hypothetical performance** (backtests, projections, targets): only with (a) policies to ensure relevance to the audience's financial situation and objectives, (b) sufficient information to understand criteria and assumptions, and (c) risks and limitations info. Generally **prohibited for mass audiences**
- [ ] **Predecessor performance**: personnel and accounts sufficiently similar; disclosures included

## 4. Testimonials, Endorsements, Third-Party Ratings

- [ ] Clear and prominent disclosure: is the promoter a **client/investor or not**; is compensation (cash or non-cash) provided; material conflicts of interest
- [ ] Written agreement with compensated promoters (> de minimis $1,000/12mo); promoter not a "bad actor" (disqualification provisions)
- [ ] Third-party ratings: disclose **date and period** of the rating, **identity of the rating provider**, and whether **compensation was paid** in connection with obtaining/using it; adviser has reasonable basis that the survey methodology was fair (structured to make it equally easy to give favorable and unfavorable responses)

## 5. Language Red Flags (any audience, any channel)

Flag these words/patterns for rework:
- "Guaranteed," "assure," "promise," "no risk," "risk-free," "can't lose," "safe" (as absolute)
- "Will" + outcome ("will outperform," "will grow") → prefer "designed to," "seeks to," "historically has"
- "Best," "top," "#1," "leading" without substantiation and source
- "Approved/vetted by the SEC" or use of "RIA" as a credential implying endorsement
- Superlatives about past picks without the fair-and-balanced context
- Fee statements that omit material fee components ("we only charge X" when other costs exist)
- Tax or legal conclusions stated as certainties ("this is tax-free" without qualifiers/scope)
- Urgency/pressure tactics ("act now before it's too late")

## 6. Required/Typical Disclosures Library

Adapt to the firm's approved language:
- **General advisory**: "Advisory services offered through [Firm], an SEC-registered investment adviser. Registration does not imply a certain level of skill or training."
- **Performance**: "Past performance is not a guarantee of future results. All investing involves risk, including possible loss of principal. Performance shown is net of fees unless otherwise stated. [Benchmark] shown for comparison; you cannot invest directly in an index."
- **Forward-looking**: "Projections and forward-looking statements are hypothetical in nature, do not reflect actual results, and are not guarantees of future results."
- **Testimonial**: "This testimonial was provided by a current client [/ non-client]. [No] compensation was provided. [Material conflicts: ...]"
- **Third-party rating**: "[Rating] awarded [date] for [period] by [provider]. [Compensation [was/was not] paid to receive or promote the rating.]"

## 7. Books and Records — Rule 204-2

- [ ] Retain a copy of every advertisement and communications relating to advice given or receipt/disbursement of funds/securities
- [ ] Retention: **5 years** from end of the fiscal year of last use/dissemination, in an easily accessible place, **the first 2 years in an appropriate office of the adviser**
- [ ] Retain substantiation backup for material claims of fact; questionnaires/surveys behind ratings; written agreements with promoters
- [ ] **Off-channel communications**: business communications via personal text/WhatsApp/personal email that aren't captured by the firm's archive are a major SEC enforcement focus (multi-billion-dollar sweep across BDs and RIAs). All business comms must occur on approved, archived channels

## 8. Broker-Dealer Rules (broker-dealer activity, including dual registrants)

- [ ] **Reg BI** (recommendations to retail customers in a BD capacity): Disclosure, Care, Conflict of Interest, and Compliance obligations; Form CRS delivered
- [ ] **FINRA Rule 2210**: retail communications fair and balanced, no exaggerated/unwarranted/misleading claims, principal approval and filing requirements for certain categories

## 9. Verdict Rubric

- **Fail** — violates a general prohibition or a specific rule requirement as written; must be fixed before sending
- **Flag** — a likely problem, or one that turns on context the review doesn't have, that a disclosure, qualifier, or rewording may resolve; show the fix
- **Note** — acceptable as written, but worth the reviewer seeing; a best-practice improvement is available
